Set up and govern Cowork
Everything your rollout team needs to set up, govern, and roll out Cowork.
Plan your rollout
Setup checklist
Get the fundamentals in place so your team can start using Cowork. Your progress saves in this browser.
Train your team
Establish champion program
Recruit and equip department champions to drive adoption from inside each team.
Build your program
Design enablement program
Sequence training, office hours, and self-serve resources for each cohort.
Plan enablement
Share Anthropic courses
Self-paced courses your team can take on their own time. Send the catalog with your launch announcement so everyone has a place to keep learning.
Browse courses
Explore AI Fluency behaviors
The 4 Ds: Delegation, Description, Discernment, and Diligence. What fluent Cowork use looks like, so you can coach toward it.
Read the framework
Learn more
Reference
- Deploy Claude for Mac Help Center(opens in new tab)Help Center
- Deploy Claude for Windows Help Center(opens in new tab)Help Center
- Restrict access with IP allowlisting Help Center(opens in new tab)Help Center
- Enforce tenant restrictions Help Center(opens in new tab)Help Center
- Manage group spend limits Help Center(opens in new tab)Help Center
- Cowork monitoring reference Guide(opens in new tab)Guide
- Set organization instructions Help Center(opens in new tab)Help Center
- Cowork on third-party platforms Guide(opens in new tab)Guide
- Set up and manage the new unified Claude experience for your Enterprise organization Help Center(opens in new tab)Help Center
- Claude Cowork and unified Claude security best practices Guide(opens in new tab)Guide
- Claude Cowork Desktop Security Architecture Guide(opens in new tab)Guide
- Claude Cowork Security Overview (Third-party platforms) Guide(opens in new tab)Guide
- Claude for Excel, PowerPoint, Word: Architecture Overview (Anthropic first party) Guide(opens in new tab)Guide
- Claude for Excel, PowerPoint, Word: Architecture Overview (Third party platforms) Guide(opens in new tab)Guide
- How a $2 billion venture fund made Claude Cowork its shared firm infrastructure Guide(opens in new tab)Guide
- How Jamf reached 89% active usage in eight weeks with Claude Enterprise in AWS Marketplace Guide(opens in new tab)Guide
- How Zapier's marketing and engineering teams use Claude Cowork to delegate real work Guide(opens in new tab)Guide
- HubSpot product and marketing leaders on scaling Claude Cowork Guide(opens in new tab)Guide